Claude adoption roadmap
8 min readMost successful Claude rollouts follow this sequence: the team lays the foundation for a pilot program, runs a pilot, and scales out to the rest of the organization. Anthropic's recommended adoption playbook (opens in new tab) maps out these three phases.
Phase 1: Lay the foundation
Before launching a Claude pilot program, the responsible team needs to put all access and connectors in place. For most firms, this means standing up Claude on the first-party API, Amazon Bedrock, Google Vertex AI, or Microsoft Foundry—whichever keeps Claude inside the firm's existing cloud perimeter. Enterprise controls for SSO, SCIM, audit logs, and custom data retention need to be configured at this stage. Scope governance in parallel: model risk management, SEC/FINRA alignment, and data-privacy (GDPR/CCPA) review should run alongside access setup.
The connector set usually starts with the Microsoft 365 connector for Outlook, Teams, SharePoint, and OneDrive access, plus one or two market data research or document providers that the pilot team uses. Those could be FactSet, S&P Capital IQ, Morningstar, Moody's, Chronograph, Egnyte, etc. Firms can install these a la carte as MCP connectors, or access them inside one of Anthropic's finance plugins (opens in new tab) (note: they still need to be set up individually).
Next, choose the teams that will be using the pilot and let them surface use cases that matter to their function rather than prescribing from above. Choose two or three champion teams rather than one. A single team gives you one data point, while two or three teams will tell you whether, for example, the time savings and quality gains are repeatable or came from one team's motivation and skill. Pick teams with a motivated lead who's already experimenting with AI, as they are likely to surface the real use cases faster.
Pick work that's document-heavy and standard-shape. For front-office work, that might be creating the first draft of a research note, a pitch book section, or a credit memo. In back-office, that could be a KYC file review, a regulatory filing, or a claims summary. Avoid piloting Claude on novel or high-stakes work.
Pro-tip: Have your champions leverage pre-configured plugins so they get value in the first session. The cold-start problem is real: if someone opens Claude Cowork and doesn't know what to do, they'll close it. But if they open it, type /morning-briefing, and get something useful in ninety seconds, they return.
Phase 2: Pilot
At this stage, champions are running real workflows with real data and measuring the pilot's success against criteria you have defined upfront. Time saved is a common metric used here, tracking the team's cycle time on the pilot job before and after Claude. Another one is how often a user keeps Claude's draft without a meaningful rewrite. Together, these two criteria help you assess whether the pilot is working.
Another strong signal that a pilot is working is when champions start to build their own skills. For example, a credit analyst takes the memo workflow she's been running by hand and turns it into a skill with the firm's template, credit policy, and approval flow embedded, and that is now a skill the rest of the org can begin using immediately.
In most pilots, Claude's product surfaces come online in a specific order. Skills and plugins come first because they're low-risk and high-reuse. The Microsoft 365 add-ins come next, extending what a pilot team has built into Excel, PowerPoint, Word, and Outlook, where the bulk of front- and back-office work actually happens. Claude Cowork tends to come in at the back end of the pilot, when the team's ready to move from single-document work to project-level work that spans files and apps.
Pro-tip: Schedule weekly check-ins with your pilot teams; they surface edge cases fast and you want to hear about them while they're fresh and in time to course-correct before a wider rollout.
Phase 3: Scale
At this stage, plugins and skills that worked during the pilot are being rolled out to more teams across the organization through admin-managed plugin marketplaces. New hires benefit as well, as they start on day one with already encoded workflows. Onboarding is faster and the whole team can work more efficiently.
Over time, skills begin compounding across teams. A skill built for one team can be adapted for another when their work shares workflows or structure. For example, a fraud review workflow and an AML check workflow share most of their structure. Adding a second team usually goes faster than the first, and the firm's skill library grows.
Pro-tip: Provision plugins at the admin level rather than letting individuals install them ad hoc. Admin-provisioned plugins give you consistency across teams, security controls from the first user, and a single place to push updates when you improve a workflow.
The table below summarizes the actions you would take at each stage and what you can expect to see as you go through rollout.
| Phase | Actions | Phase |
|---|---|---|
| Foundation | Security review. Identify 2–3 champion teams. Install pre-built plugins. Connect 1–2 core systems. | Champions reporting back use cases. First "this saved me an hour" moments. |
| Pilot | Champions run real workflows. Weekly check-ins. Measure against defined criteria. Demo wins to adjacent teams. | Measurable time savings. Champions building and scheduling custom skills. Pull from other teams. |
| Scale | Admin-provisioned plugin marketplace. Encode pilot learnings as org-wide skills. Onboard the next wave of users. | Skills shared across teams. New hires ramping on encoded workflows. Declining support tickets for "how do I do this." |
Industry use cases
The work financial services teams tend to bring to Claude first is output-heavy (spreadsheets, presentations, documents), follows a standard shape, and gets reviewed by a senior person before it ships. For example, Claude takes on the drafting so reviewers can focus on the work that requires judgment. The sections below show what that looks like across four financial services sectors. They are illustrative, rather than exhaustive.
If your team is doing interesting and impactful work with Claude that we haven't mentioned here, reach out at sales@anthropic.com.
Investment banking and private equity
Teams spend most of their time on documents that need to get built fast and are reviewed by senior bankers. Claude speeds up the drafting, saving analysts hours and reducing deal cycle times with:
- Pitch book drafting
- Comps tables and valuations support (opens in new tab)
- CIM / teaser creation
- LBO model build and analysis
Retail and commercial banking
Teams spend the majority of their time on documents that follow standard formats. Claude can reduce turnaround times for underwriting and improve coverage ratios with:
- Branch P&L reporting
- Branch policy and procedure lookup for frontline staff
- Deal origination pitches
Wealth and asset management
Portfolio managers and client-facing teams need to turn positions, performance, and research into material a client can read. Claude handles the document production so the PM can spend time on judgment calls and can enable higher AUM per advisor, reduced reporting time, and lower recon error rates with:
- Portfolio reporting and investment committee memos (opens in new tab)
- LBO model build and review
- Performance decks
- Month-end close and reconciliation support (opens in new tab)
Insurance
Insurance work sits across a mix of structured data and unstructured documents, much of it in regulated filings. Claude can improve accuracy across the books, from filing accuracy to effective tax rates and recon error rates with:
- Actuarial workbook review
- Regulatory filing slides prep
- Scenario and liability modeling