3 min read

Foreword

3 min read
24 min remaining

AI is rapidly transforming financial services. As executives face pressures on margins, talent, and regulation, they are embracing AI technology for faster, better answers.

A 2026 NVIDIA survey (opens in new tab) found that 61% of financial services firms are using or assessing generative AI, with 89% reporting that AI has increased revenue while lowering costs. Across trading, underwriting, lending, and advising, the industry has historically been fast to adopt any technology that offers an edge in research and productivity. Today, that's agentic AI: systems that act on the work, not just answer questions about it. The NVIDIA survey found that 42% of firms are using or assessing agentic AI, with more than half of them (56%) citing knowledge management and retrieval as their top overall use cases for AI agents.

At Anthropic, we are seeing this in action. Claude has changed how teams get answers and Claude Code has transformed how engineers build software. Claude Cowork has brought that same execution power to analysts and operators whose work revolves around documents and data.

Financial services organizations are using Claude for research, deal work, analysis, claims, model reviews, reporting, and more. Most firms run more than one Claude product: Claude for chat and research, Claude Cowork for project-level work across files and apps, Claude Code for quantitative and engineering teams, Claude for Microsoft 365 for the hours spent in Excel, PowerPoint, and Word, and the Claude Platform and Claude Managed Agents for building and deploying custom applications on Claude.

This guide walks through each product, offers customer examples from across the industry, and tips on how to roll out Claude inside your firm.