3 min read
Getting started
3 min read3 min remaining
The Claude ecosystem for financial services spans connectors, plugins, partner MCP apps, and ten pre-built agent roles for front- and back-office work. All of it runs on the enterprise controls regulated firms require (opens in new tab), including SSO, SCIM, audit logs (opens in new tab), custom data retention (opens in new tab), and ISO/IEC 42001:2023 certification (opens in new tab).
To explore how Claude fits your firm, visit Claude for Financial Services (opens in new tab) or contact your Anthropic account team at sales@anthropic.com (opens in new tab).
Resources
- Claude for financial services (opens in new tab): a high-level overview of how Claude helps financial institutions improve how they serve markets and manage risk.
- Finance tutorials on Claude.com (opens in new tab): step-by-step guides covering financial analysis workflows, using PitchBook and FactSet for research, installing the financial services plugins, Excel-based modeling, and more.
- Claude skills catalog (opens in new tab): Anthropic's public catalog of community-contributed skills, useful for finding pre-built skills before authoring your own.
- Open-source financial services plugins repository (opens in new tab): The GitHub repo where Anthropic publishes the finance plugins covered in this guide.
- Case study: Newfront modernizes insurance experiences with Claude (opens in new tab): A modern insurance brokerage uses Claude to automate tedious insurance tasks and provide instant support to its 20% market share of US unicorn startups.
- Case study: Hebbia helps knowledge workers save thousands of hours with Claude (opens in new tab): Built on Claude, this AI platform for knowledge work serves over a third of the top 50 asset managers and Tier 1 investment banks and law firms.