8 min read

Product overview

8 min read
21 min remaining

Pillar 01: Chat

Every knowledge worker

The on-ramp. Conversational access for drafting, research, analysis, and Q&A — in the browser and embedded in Microsoft 365.

  • Policy and memo drafting
  • Research synthesis
  • Email and client comms

Pillar 02: Cowork

Business operators and analysts

Multi-step work done for you. Claude operates across the tools your people already use — inbox, files, CRM, internal systems — with humans in the loop.

  • Deal room prep
  • KYC and onboarding
  • Portfolio and ops reviews

Pillar 03: Code

Engineers and quants

The on-ramp. Conversational access for drafting, research, analysis, and Q&A — in the browser and embedded in Microsoft 365.

  • Legacy COBOL and Java migration
  • Quant notebooks and models
  • Test and review automation

Claude shows up to work in two forms: products your teams use directly such as Claude Chat, Claude Cowork, Claude Code, and the Microsoft 365 add-ins, as well as the Claude Platform, for firms building and running their own applications and agents.

Claude Chat

The Claude web and desktop app, at Claude.ai (opens in new tab), is a chat interface for research and drafting. An analyst might use it, for example, to summarize an earnings transcript or pressure-test a thesis before a memo goes to the committee. It is often the first place a new user starts.

Claude Cowork

Claude Cowork (opens in new tab) is a desktop application where Claude works across local files and connected apps to complete multi-step projects. It can read and write local documents, call connected services such as Google Drive, Gmail, Box, and Asana, and coordinate multi-step work across files and apps. Examples of the kind of project this is suited to include building a pitch book, reconciling a month-end close, or preparing a board packet.

Claude Code

Claude Code (opens in new tab) is a command-line interface for technical teams: quantitative researchers, data engineers, and platform teams building internal tools. Finance firms use Claude Code to write and audit quantitative code, including trading logic and data pipelines under version control.

Claude for Microsoft 365

Teams can use Claude within the Microsoft 365 suite in two ways. Add-ins from the Microsoft Marketplace put Claude inside Outlook, Excel (opens in new tab), PowerPoint (opens in new tab), and Word (opens in new tab), so an analyst can update a financial model (opens in new tab) built in Excel, explain it with cell-level citations, and turn it into a slide without leaving the app (opens in new tab). The Microsoft 365 connector (opens in new tab) lets Claude search and analyze content in Outlook, Teams, SharePoint, and OneDrive from chat, Cowork, or the add-ins. Context carries across the suite, so a model built in Excel can be turned into a slide or a client email without the analyst rebuilding anything.

Claude Platform

The Claude Platform (opens in new tab) is Anthropic's API for firms building their own applications on Claude. Quantitative teams, platform engineers, and internal tools teams use it to embed Claude directly into trading platforms, risk systems, KYC and underwriting applications, and other production workflows.

Claude Managed Agents

Claude Managed Agents (opens in new tab) is Anthropic's suite of composable APIs for building and deploying cloud-hosted agents on the Claude Platform. A firm builds an agent on the platform and Anthropic runs it as a cloud service, with the production scaffolding Managed Agents provides (long running sessions, scoped permissions, managed credential vaults, and full execution tracing built in). Financial services firms use Managed Agents to run agents programmatically, for example, a Valuation Reviewer agent handling month-end reconciliation across a multi-hour close.

Claude product matrix: when to use what

Claude products compared by use case, users, where they run, and example tasks
SurfaceBest forPrimary usersWhere it runsExample task
Claude ChatConversational drafting, research, and analysis in a chat interfaceAnyoneBrowser, desktop, mobile"Summarize this report and draft a response."
Claude CodeAgentic coding inside a repo — building, refactoring, testingDevelopersTerminal, IDE"Refactor this module and run the tests."
Claude CoworkCross-app knowledge work that touches files and multiple toolsKnowledge workers (analysts, PMs, operators, researchers)Claude desktop app"Read the five vendor PDFs in my Downloads folder, compare them on price and SLAs, and put the result in a spreadsheet."
Claude for Microsoft 365In-place drafting, modeling, and editing across the Microsoft 365 suite; context carries across appsKnowledge workers (analysts, PMs, operators, researchers)Outlook, Excel, PowerPoint, Word (add-ins); Teams, SharePoint, OneDrive (via M365 connector)"Update this DCF with the new guidance and turn it into a three-slide deck."
Claude Platform (API)Building custom applications on Claude; embedding Claude into internal systems and production workflowsDevelopers, quantitative teams, platform and engineering teamsAnthropic API, Amazon Bedrock, Google Vertex AI, Microsoft Foundry"Add Claude to our advisor platform to draft personalized portfolio commentary at scale, with a human in the loop."
Claude Managed AgentsRunning custom agents as hosted cloud services with Anthropic handling the runtimePlatform and engineering teamsClaude Platform (hosted by Anthropic)"Deploy our Valuation Reviewer agent as a managed service with scoped permissions and audit tracing."

Customizing Claude: connectors, skills, and plugins

Claude becomes specific to a financial services firm through three building blocks: connectors that give it access to the firm's data, skills that teach it how to complete specific tasks in a repeatable way, and plugins that bundle skills, subagents, and connectors into installable packages for a specific job.

MCP Connectors

MCP Connectors give Claude access to a specific data source over the Model Context Protocol (MCP) (opens in new tab), an open standard that lets Claude query the provider's system directly rather than working off an uploaded copy. This is important for firms with strict data-residency or entitlement requirements.

Skills

Skills are reusable, encoded workflows—instructions, templates, and optionally scripts—that teach Claude how to complete specific tasks in a repeatable way. They are especially valuable in heavily regulated industries like financial services and insurance, where consistency matters.

Skills are best used for work that follows a standard format. For example, a credit memo skill captures the firm's template, required disclosures, and formatting, and a KYC skill captures the onboarding checks the compliance team runs on every new client.

Anthropic has pre-built skills for PDF (opens in new tab), Word (opens in new tab), Excel (opens in new tab), and PowerPoint (opens in new tab) creation. Firms can also build their own skills. Simple skills are written in Markdown with no code; more advanced ones can include executable scripts. Either way, skills are then uploaded in Claude.ai settings (via the customize tab in both web and desktop), Claude Code, or the API.

MCP connectors relevant to financial services firms

  • Credit and risk data: Dun & Bradstreet, Moody's, Verisk
  • Market and company data: Daloopa, FactSet, Fiscal.ai, LSEG, MSCI, Morningstar, PitchBook, S&P Capital IQ, FMP
  • Industry research and expert networks: GLG, Guidepoint, IBISWorld, Third Bridge
  • News and real-time feeds: Aiera, MT Newswires
  • Diligence and data rooms: Chronograph, Egnyte, SS&C Intralinks
  • Productivity and collaboration: Asana, Box, Google Workspace, Microsoft 365, SharePoint, Slack

Pre-built finance agent reference architectures

Anthropic has shipped ten pre-built agent reference architectures for financial services work that packages up the skills, tools, and data connections a specific workflow needs into a template. Firms can then customize those templates to their modeling standards, data sources, and review steps.

Examples include:

Research and client coverage

  • Pitch builder creates target lists, runs comparables, and drafts pitchbooks for client meetings;
  • Meeting preparer assembles client and counterparty briefs ahead of calls;
  • Earnings reviewer reads transcripts and filings, updates models, and flags thesis-relevant changes;
  • Model builder builds and maintains financial models from filings, data feeds, and analyst inputs.
  • Market researcher: tracks sector and issuer developments, synthesizes news, filings, and broker research, and flags items for credit and risk review.

Finance and operations

  • General ledger reconciler reconciles general ledger accounts and runs net asset value calculations against the books of record;
  • KYC screener assembles entity files, reviews source documents, and packages escalations for compliance review;
  • Month-end closer runs the close checklist, prepares journal entries, and produces close reports;
  • Statement auditor reviews financial statements for consistency, completeness, and audit-readiness;
  • Valuation reviewer checks valuations against comparables, methodology, and the firm's review standards;

Each role can run as a plugin in Cowork and the Microsoft 365 add-ins for desktop use with a human in the loop, or via Claude Managed Agents in the Claude Platform. Either way, analysts stay in the loop, reviewing, iterating on, and approving the agent's outputs before anything moves downstream.