2 min read

Building an AI-first financial enterprise: real-world examples

2 min read
13 min remaining

Claude is changing how financial services teams work, from investment banking to wealth management to insurance. The firms adopting AI across their workloads, whether front-office or back-office, are reporting meaningful shifts in how analyst and specialist hours are spent, and in how efficiently work gets done.

AIG is using Claude inside underwriting to compress review timelines by more than 5x in early rollouts and raise data accuracy from 75% to over 90%. Read the announcement (opens in new tab).

“Our partnership with Anthropic will fundamentally transform how we approach underwriting at scale... This collaboration is about propelling growth and providing our underwriters the tools to make better decisions at an accelerated pace, ultimately driving our ability to serve more clients with greater insight.”
Peter ZaffinoCEO, AIG

IG Group, a global online trading and financial services firm, has streamlined internal processes across teams, with the analytics function alone saving 70 hours a week on AI-assisted analytics and query handling. Read the customer story (opens in new tab).

“We achieved full ROI within the first three months, through productivity improvements, speed-to-market gains, and agency cost reductions. In some use cases, productivity increased by 100%, beyond my wildest expectations.”
Olga PirogGlobal Head of Data and AI Transformation, IG Group

Commonwealth Bank of Australia is building its AI transformation on Claude, with early focus on fraud prevention and customer service enhancement. Read the announcement (opens in new tab).

“Our strategic partnership with Anthropic is foundational to our success and our strategy to become a global leader in AI innovation in banking. Claude's advanced capabilities, combined with Anthropic's commitment to safety, are central to our purpose of harnessing AI responsibly, as we drive for transformation in critical areas like fraud prevention & customer service enhancement.”
Rodrigo CastilloChief Technology Officer, Commonwealth Bank of Australia

Moody's is building an MCP application that brings its credit analysis and compliance agents directly into Claude's environment. Powered by Moody's connected intelligence of 600M+ entities, 2 billion ownership links, and cross-domain risk data, these agents have already cut credit memo prep time from 40 hours to 2 minutes. Read the press release (opens in new tab).

“As AI becomes the interface for decisions, trust becomes the standard. Moody's decision-grade connected intelligence is key to unlocking AI for high-stakes credit and compliance decision-making.”
Rob FauberPresident & Chief Executive Officer, Moody's